## Contributing to documentation

The documentation for this SDK lives at [platform.claude.com/docs/en/api/sdks/php](https://platform.claude.com/docs/en/api/sdks/php). To suggest changes, open an issue.

## Setting up the environment

This repository uses [Composer](https://getcomposer.org/) for dependency management.

To set up the repository, run:

```sh
$ composer install
```

Or use the bootstrap script:

```sh
$ ./scripts/bootstrap
```

## Modifying/Adding code

Most of the SDK is generated code. Modifications to code will be persisted between generations, but may
result in merge conflicts between manual patches and changes from the generator. The generator will never
modify the contents of the `examples/` directory.

## Adding and running examples

All files in the `examples/` directory are not modified by the generator and can be freely edited or added to.

## Running tests

Most tests require you to [set up a mock server](https://github.com/stoplightio/prism) against the OpenAPI spec to run the tests.

```sh
$ npx prism mock path/to/your/openapi.yml
```

```sh
$ ./scripts/test
```

## Linting and formatting

This repository uses [PHPStan](https://phpstan.org/) for static analysis and [PHP CS Fixer](https://cs.symfony.com/) for formatting.

To lint:

```sh
$ ./scripts/lint
```

To format:

```sh
$ ./scripts/format
```

## Publishing and releases

Changes made to this repository via the automated release PR pipeline should publish to Packagist automatically. If
the changes aren't made through the automated pipeline, you may want to make releases manually.

## License

By contributing to this repository, you agree that your contributions are licensed under the Apache License, Version 2.0 (see [LICENSE](LICENSE)).
