# Migration guide

To upgrade to version 1 of the SDK, follow the [migration guide](https://platform.claude.com/docs/en/api/migration-2026-10-21#php) in the Claude API docs.
