# Anthropic SDK for PHP

[![Packagist Version](https://img.shields.io/packagist/v/anthropic-ai/sdk.svg)](https://packagist.org/packages/anthropic-ai/sdk)

The Anthropic SDK for PHP provides access to the [Claude API](https://docs.anthropic.com/en/api/) from PHP applications.

## Documentation

Full documentation is available at **[platform.claude.com/docs/en/api/sdks/php](https://platform.claude.com/docs/en/api/sdks/php)**.

## Installation

<!-- x-release-please-start-version -->

```sh
composer require "anthropic-ai/sdk:^1.25.0"
```

<!-- x-release-please-end -->

The SDK needs a [PSR-18](https://www.php-fig.org/psr/psr-18/) HTTP client. If you don't have one installed, add Guzzle:

```sh
composer require guzzlehttp/guzzle
```

## Getting started

```php
<?php

use Anthropic\Client;
use Anthropic\Messages\Model;

$client = new Client(
  apiKey: getenv('ANTHROPIC_API_KEY') ?: 'my-anthropic-api-key'
);

$message = $client->messages->create(
  maxTokens: 1024,
  messages: [['role' => 'user', 'content' => 'Hello, Claude']],
  model: Model::CLAUDE_OPUS_5_6,
);

var_dump($message->content);
```

## Requirements

PHP 8.1.0+

## Contributing

See [CONTRIBUTING.md](./CONTRIBUTING.md).

## License

This project is licensed under the Apache License, Version 2.0. See the [LICENSE](LICENSE) file for details. Versions released before the change from the MIT License, and third-party contributions merged before it, remain under the MIT License. See [LICENSE-MIT](LICENSE-MIT).
