# Review instructions

## Report these as Important, as well as functional bugs

- A violation of this repository's `CLAUDE.md`. Quote the rule
- A new public name, parameter or option that the PR description does not list
- A new hand-written public name, parameter or option with a word in the wrong
  case, unless it overrides or implements an existing one, or is the same option
  on another client. In PascalCase and camelCase:
  - An initialism must be in capitals (`APIKey`, `UserID`), unless it starts a camelCase name
  - A product name that isn't an initialism must keep its capitals (`GitLab`)
- A behavior change that still applies with the PR's feature switched off
- A client-side copy of validation that the API does
- A new runtime check of an API response, including a model's tool input, or a
  new runtime type check of input the caller's types cover, even in a language
  that doesn't enforce them, where the code could go on without it. A clearer
  error for a value that would fail anyway isn't a reason, and neither is being
  more idiomatic or more robust. This rule doesn't cover a null check on an
  optional value, a value that decides a security or permission question, a tool
  runner parsing a model's tool input into the tool's declared type, or reading
  into an error body that may not be an object, where that read would otherwise
  throw, though the fields it reads still pass through as-is
- Code that validates, reorders, defaults or drops part of a request the caller
  built
- Code that fails on an enum member, union variant or field this version does
  not know
- A fix made to one copy of logic that exists more than once
- A behavior change with no test that fails before it and passes after
- A hand-written list of fields, variants or names that generated code also
  carries, where a missed member would cause a bug, with no tripwire test
- A comment that restates the code, or that runs past three lines on a symbol
  that is not public

## Don't report these

- A missing runtime check of an API response, a missing runtime type check of
  input the caller's types cover, or missing client-side validation. Don't
  suggest one as an idiom or for robustness. The exceptions are a value that
  decides a security or permission question, and reading into an error body that
  may not be an object, where that read would otherwise throw, though the fields
  it reads still pass through as-is
- What an application can do to its own process, credentials or telemetry

## This repository's own rules

The generator writes the rest of this file. Rules for reviewing this
repository's hand-written code go in this section, and a change anywhere else in
the file belongs in the generator.

### Report these as Important, as well as functional bugs

- A change to `src/Core/Concerns/SdkModel.php` or `src/Core/Conversion/`, which
  the generator writes
- A new `parse_str()` or `http_build_query()` on a query string the SDK passes
  on. `parse_str()` renames keys such as `page.token`, and both change how
  arrays and values are encoded
- `json_decode()` with `associative` true on JSON that is encoded again, whether
  as a request body or as a response body the SDK passes on, because an empty
  object comes back as `[]`. Decode to `stdClass` instead
- A call to a function added after PHP 8.1, such as `ini_parse_quantity()`,
  `json_validate()`, `str_increment()`, `mb_str_pad()`, `array_find()` or
  `array_any()`. The package supports PHP 8.1, and CI runs 8.3
- A change to a file in `src/Foundry/Services/` that its `Mantle` counterpart in
  `src/Bedrock/Services/` does not get, or the reverse, unless the platforms
  differ on that point
- A new test file for a class that already has one. A class under
  `src/Lib/<Area>/` with no test file gets one under `tests/Lib/<Area>/`

### Don't report these

- An `@internal` helper class declared in the file of its only user, unless it
  names a class from an optional package
- An `assert()` whose only job is to narrow a type for PHPStan, on a value the
  code already guarantees
